# Build an MCP App
Source: https://modelcontextprotocol.io/extensions/apps/build

Getting started guide for building interactive UI applications with MCP Apps

## Prerequisites

You'll need [Node.js](https://nodejs.org/en/download) 20 or higher. Familiarity
with [MCP tools](/specification/latest/server/tools) and
[resources](/specification/latest/server/resources) is recommended since MCP
Apps combine both primitives. Experience with the
[MCP TypeScript SDK](https://github.com/modelcontextprotocol/typescript-sdk)
will help you better understand the server-side patterns.

## Getting started

The fastest way to create an MCP App is using an AI coding agent with the MCP
Apps skill. If you prefer to set up a project manually, skip to
[Manual setup](#manual-setup).

### Using an AI coding agent

AI coding agents with Skills support can scaffold a complete MCP App project for
you. Skills are folders of instructions and resources that your agent loads when
relevant. They teach the AI how to perform specialized tasks like creating MCP
Apps.

The `create-mcp-app` skill includes architecture guidance, best practices, and
working examples that the agent uses to generate your project.

**1. Install the skill**

If you are using Claude Code, you can install the skill directly with:

```
/plugin marketplace add modelcontextprotocol/ext-apps
/plugin install mcp-apps@modelcontextprotocol-ext-apps
```

You can also use the [Vercel Skills CLI](https://skills.sh/) to install skills across different AI coding agents:

```bash theme={null}
npx skills add modelcontextprotocol/ext-apps
```

Alternatively, you can install the skill manually by cloning the ext-apps repository:

```bash theme={null}
git clone https://github.com/modelcontextprotocol/ext-apps.git
```

And then copying the skill to the appropriate location for your agent:

| Agent | Skills directory (macOS/Linux) | Skills directory (Windows) |
| - | - | - |
| [Claude Code](https://docs.anthropic.com/en/docs/claude-code/skills) | `~/.claude/skills/` | `%USERPROFILE%\.claude\skills\` |
| [VS Code](https://code.visualstudio.com/docs/copilot/customization/agent-skills) and [GitHub Copilot](https://docs.github.com/en/copilot/concepts/agents/about-agent-skills) | `~/.copilot/skills/` | `%USERPROFILE%\.copilot\skills\` |
| [Gemini CLI](https://geminicli.com/docs/cli/skills/) | `~/.gemini/skills/` | `%USERPROFILE%\.gemini\skills\` |
| [Cline](https://cline.bot/blog/cline-3-48-0-skills-and-websearch-make-cline-smarter) | `~/.cline/skills/` | `%USERPROFILE%\.cline\skills\` |
| [Goose](https://goose-docs.ai/docs/guides/context-engineering/using-skills/) | `~/.config/goose/skills/` | `%USERPROFILE%\.config\goose\skills\` |
| [Codex](https://developers.openai.com/codex/skills/) | `~/.codex/skills/` | `%USERPROFILE%\.codex\skills\` |
| [Cursor](https://cursor.com/docs/context/skills) | `~/.cursor/skills/` | `%USERPROFILE%\.cursor\skills\` |

> [!NOTE]
>
> This list is not comprehensive. Other agents may support skills in different locations; check your agent's documentation.

For example, with Claude Code you can install the skill globally (available in all projects):

```bash macOS/Linux theme={null}
cp -r ext-apps/plugins/mcp-apps/skills/create-mcp-app ~/.claude/skills/create-mcp-app
```

```powershell Windows theme={null}
Copy-Item -Recurse ext-apps\plugins\mcp-apps\skills\create-mcp-app $env:USERPROFILE\.claude\skills\create-mcp-app
```

Or install it for a single project only by copying to `.claude/skills/` in your project directory:

```bash macOS/Linux theme={null}
mkdir -p .claude/skills && cp -r ext-apps/plugins/mcp-apps/skills/create-mcp-app .claude/skills/create-mcp-app
```

```powershell Windows theme={null}
New-Item -ItemType Directory -Force -Path .claude\skills | Out-Null; Copy-Item -Recurse ext-apps\plugins\mcp-apps\skills\create-mcp-app .claude\skills\create-mcp-app
```

To verify the skill is installed, ask your agent "What skills do you have access to?" — you should see `create-mcp-app` as one of the available skills.

**2. Create your app**

Ask your AI coding agent to build it:

```
Create an MCP App that displays a color picker
```

The agent will recognize the `create-mcp-app` skill is relevant, load its instructions, then scaffold a complete project with server, UI, and configuration files.

![Creating a new MCP App with Claude Code](https://mintcdn.com/mcp/GU_E-622SLWFdCrP/images/quickstart-apps/create-mcp-app-skill.gif?s=6c3a3b8a7590b5e97b5c3d8480a9ab12)

Creating a new MCP App with Claude Code

**3. Run your app**

```bash macOS/Linux theme={null}
npm install && npm run build && npm run serve
```

```powershell Windows theme={null}
npm install; npm run build; npm run serve
```

> [!TIP]
>
> You might need to make sure that you are first in the **app folder** before running the commands above.

**4. Test your app**

Follow the instructions in [Testing your app](#testing-your-app) below. For the color picker example, start a new chat and ask Claude to provide you a color picker.

![Testing the color picker in Claude](https://mintcdn.com/mcp/GU_E-622SLWFdCrP/images/quickstart-apps/test-color-picker.gif?s=09413b99bc31d7edc7f9aa22df4faa6a)

Testing the color picker in Claude

### Manual setup

If you're not using an AI coding agent, or prefer to understand the setup
process, follow these steps.

**1. Create the project structure**

A typical MCP App project separates the server code from the UI code:

**my-mcp-app**

**package.json**

**tsconfig.json**

**vite.config.ts**

**server.ts**

**mcp-app.html**

**src**

**mcp-app.ts**

The server registers the tool and serves the UI resource. The UI resource will eventually be rendered in a secure iframe with deny-by-default CSP configuration. If your app has CSS and JS assets, you will need to [configure CSP](https://apps.extensions.modelcontextprotocol.io/api/documents/Patterns.html#configuring-csp-and-cors), or you can bundle your assets into the HTML with a tool like `vite-plugin-singlefile`, which is what we will do in this tutorial.

**2. Install dependencies**

```bash theme={null}
npm install @modelcontextprotocol/ext-apps @modelcontextprotocol/server @modelcontextprotocol/node @modelcontextprotocol/express express cors
npm install -D typescript vite vite-plugin-singlefile @types/express @types/cors tsx
```

The `ext-apps` package provides helpers for both the server side (registering tools and resources) and the client side (the `App` class for UI-to-host communication). Vite with the `vite-plugin-singlefile` plugin is used here to bundle your UI and assets into a single HTML file for convenience, but this is optional — you can use any bundler or serve unbundled files if you [configure CSP](https://apps.extensions.modelcontextprotocol.io/api/documents/Patterns.html#configuring-csp-and-cors).

**3. Configure the project**

> [tab] package.json
>
> The `"type": "module"` setting enables ES module syntax. The `serve` script runs your server using `tsx` for TypeScript execution.
>
> ```json theme={null}
> {
>   "type": "module",
>   "scripts": {
>     "build": "vite build",
>     "serve": "npx tsx server.ts"
>   }
> }
> ```

> [tab] tsconfig.json
>
> The TypeScript configuration targets modern JavaScript (`ES2022`) and uses ESNext modules with bundler resolution, which works well with Vite. The `include` array covers both the server code in the root and UI code in `src/`.
>
> ```json theme={null}
> {
>   "compilerOptions": {
>     "target": "ES2022",
>     "module": "ESNext",
>     "moduleResolution": "bundler",
>     "strict": true,
>     "esModuleInterop": true,
>     "skipLibCheck": true,
>     "outDir": "dist"
>   },
>   "include": ["*.ts", "src/**/*.ts"]
> }
> ```

> [tab] vite.config.ts
>
> ```typescript theme={null}
> import { defineConfig } from "vite";
> import { viteSingleFile } from "vite-plugin-singlefile";
>
> export default defineConfig({
>   plugins: [viteSingleFile()],
>   build: {
>     outDir: "dist",
>     rollupOptions: {
>       input: "mcp-app.html",
>     },
>   },
> });
> ```

**4. Build the project**

With the project structure and configuration in place, continue to [Building an MCP App](#building-an-mcp-app) below to implement the server and UI.

## Building an MCP App

Let's build a simple app that displays the current server time. This example
demonstrates the full pattern: registering a tool with UI metadata, serving the
bundled HTML as a resource, and building a UI that communicates with the server.

### Server implementation

The server needs to do two things: register a tool that includes the
`_meta.ui.resourceUri` field, and register a resource handler that serves the
bundled HTML. Here's the complete server file:

```typescript theme={null}
// server.ts
console.log("Starting MCP App server...");

import { originValidation } from "@modelcontextprotocol/express";
import { toNodeHandler } from "@modelcontextprotocol/node";
import { createMcpHandler, McpServer } from "@modelcontextprotocol/server";
import {
  registerAppTool,
  registerAppResource,
  RESOURCE_MIME_TYPE,
} from "@modelcontextprotocol/ext-apps/server";
import cors from "cors";
import express from "express";
import fs from "node:fs/promises";
import path from "node:path";

// The ui:// scheme tells hosts this is an MCP App resource.
// The path structure is arbitrary; organize it however makes sense for your app.
const resourceUri = "ui://get-time/mcp-app.html";

// Called once per request, so concurrent requests don't share a server
function createServer() {
  const server = new McpServer({
    name: "My MCP App Server",
    version: "1.0.0",
  });

  // Register the tool that returns the current time
  registerAppTool(
    server,
    "get-time",
    {
      title: "Get Time",
      description: "Returns the current server time.",
      _meta: { ui: { resourceUri } },
    },
    async () => {
      const time = new Date().toISOString();
      return {
        content: [{ type: "text", text: time }],
      };
    },
  );

  // Register the resource that serves the bundled HTML
  registerAppResource(
    server,
    resourceUri,
    resourceUri,
    { mimeType: RESOURCE_MIME_TYPE },
    async () => {
      const html = await fs.readFile(
        path.join(import.meta.dirname, "dist", "mcp-app.html"),
        "utf-8",
      );
      return {
        contents: [
          { uri: resourceUri, mimeType: RESOURCE_MIME_TYPE, text: html },
        ],
      };
    },
  );

  return server;
}

// Expose the MCP server over HTTP
const expressApp = express();
expressApp.use(cors());
// Reject browser requests from any other site
expressApp.use(originValidation(["localhost", "claude.ai"]));
expressApp.use(express.json());

const handler = toNodeHandler(createMcpHandler(createServer));
expressApp.all("/mcp", (req, res) => void handler(req, res, req.body));

expressApp.listen(3001, (err) => {
  if (err) {
    console.error("Error starting server:", err);
    process.exit(1);
  }
  console.log("Server listening on http://localhost:3001/mcp");
});
```

Let's break down the key parts:

* **`resourceUri`**: The `ui://` scheme tells hosts this is an MCP App resource.
  The path structure is arbitrary.
* **`registerAppTool`**: Registers a tool with the `_meta.ui.resourceUri` field.
  When the host calls this tool, the UI is fetched and rendered, and the tool result is passed to it upon arrival.
* **`registerAppResource`**: Serves the bundled HTML when the host requests the UI resource.
* **Express server**: Exposes the MCP server over HTTP on port 3001.

### UI implementation

The UI consists of an HTML page and a TypeScript module that uses the `App`
class to communicate with the host. Here's the HTML:

```html theme={null}
<!-- mcp-app.html -->
<!DOCTYPE html>
<html lang="en">
  <head>
    <meta charset="UTF-8" />
    <title>Get Time App</title>
  </head>
  <body>
    <p>
      <strong>Server Time:</strong>
      <code id="server-time">Loading...</code>
    </p>
    <button id="get-time-btn">Get Server Time</button>
    <script type="module" src="/src/mcp-app.ts"></script>
  </body>
</html>
```

And the TypeScript module:

```typescript theme={null}
// src/mcp-app.ts
import { App } from "@modelcontextprotocol/ext-apps";

const serverTimeEl = document.getElementById("server-time")!;
const getTimeBtn = document.getElementById("get-time-btn")!;

const app = new App({ name: "Get Time App", version: "1.0.0" });

// Establish communication with the host
app.connect();

// Handle the initial tool result pushed by the host
app.ontoolresult = (result) => {
  const time = result.content?.find((c) => c.type === "text")?.text;
  serverTimeEl.textContent = time ?? "[ERROR]";
};

// Proactively call tools when users interact with the UI
getTimeBtn.addEventListener("click", async () => {
  const result = await app.callServerTool({
    name: "get-time",
    arguments: {},
  });
  const time = result.content?.find((c) => c.type === "text")?.text;
  serverTimeEl.textContent = time ?? "[ERROR]";
});
```

The key parts:

* **`app.connect()`**: Establishes communication with the host. Call this once
  when your app initializes.
* **`app.ontoolresult`**: A callback that fires when the host pushes a tool
  result to your app (e.g., when the tool is first called and the UI renders).
* **`app.callServerTool()`**: Lets your app proactively call tools on the server.
  Keep in mind that each call involves a round-trip to the server, so design your
  UI to handle latency gracefully.

The `App` class provides additional methods for logging, opening URLs, and
updating the model's context with structured data from your app. See the full
[API documentation](https://apps.extensions.modelcontextprotocol.io/api/).

## Testing your app

To test your MCP App, build the UI and start your local server:

```bash macOS/Linux theme={null}
npm run build && npm run serve
```

```powershell Windows theme={null}
npm run build; npm run serve
```

In the default configuration, your server will be available at
`http://localhost:3001/mcp`. However, to see your app render, you need an MCP
host that supports MCP Apps. You have several options.

### Testing with Claude

[Claude](https://claude.ai) (web) and [Claude Desktop](https://claude.ai/download)
support MCP Apps. For local development, you'll need to expose your server to
the internet. You can run an MCP server locally and use tools like `cloudflared`
to tunnel traffic through.

In a separate terminal, run:

```bash theme={null}
npx cloudflared tunnel --url http://localhost:3001
```

Copy the generated URL, append `/mcp` (e.g., `https://random-name.trycloudflare.com/mcp`), and add it
as a [custom connector](https://support.anthropic.com/en/articles/11175166-getting-started-with-custom-connectors-using-remote-mcp)
in Claude - click on your profile, go to **Settings**, **Connectors**, and
finally **Add custom connector**.

> [!NOTE]
>
> Custom connectors are available on all Claude plans. The Free plan allows one.

![Adding a custom connector in Claude](https://mintcdn.com/mcp/GU_E-622SLWFdCrP/images/quickstart-apps/add-custom-connector.gif?s=c4ec0750413ff7575c7f9492e2713212)

Adding a custom connector in Claude

### Testing with the basic-host

The `ext-apps` repository includes a test host for development. Clone the repo and
install dependencies:

```bash macOS/Linux theme={null}
git clone https://github.com/modelcontextprotocol/ext-apps.git
cd ext-apps/examples/basic-host
npm install
```

```powershell Windows theme={null}
git clone https://github.com/modelcontextprotocol/ext-apps.git
cd ext-apps\examples\basic-host
npm install
```

Running `npm start` from `ext-apps/examples/basic-host/` will start the basic-host
test interface. To connect it to a specific server (e.g., one you're developing),
pass the `SERVERS` environment variable inline:

```bash macOS/Linux theme={null}
SERVERS='["http://localhost:3001/mcp"]' npm start
```

```powershell Windows theme={null}
$env:SERVERS='["http://localhost:3001/mcp"]'; npm start
```

Navigate to `http://localhost:8080`. You'll see a simple interface where you can
select a tool and call it. When you call your tool, the host fetches the UI
resource and renders it in a sandboxed iframe. You can then interact with your
app and verify that tool calls work correctly.

![Example of the QR code MCP App running with the basic host](https://mintcdn.com/mcp/GU_E-622SLWFdCrP/images/quickstart-apps/qr-code-server.gif?s=48a3b47239b8394017c0949162d63de9)

Testing the QR code MCP App with the basic host

## Learn more

> [card] [API Documentation](https://apps.extensions.modelcontextprotocol.io/api/)
>
> Full SDK reference and API details

> [card] [GitHub Repository](https://github.com/modelcontextprotocol/ext-apps)
>
> Source code, examples, and issue tracker

> [card] [Specification](https://github.com/modelcontextprotocol/ext-apps/blob/main/specification/2026-01-26/apps.mdx)
>
> Technical specification for implementers

## Feedback

MCP Apps is under active development. If you encounter issues or have ideas for
improvements, open an issue on the
[GitHub repository](https://github.com/modelcontextprotocol/ext-apps/issues).
For broader discussions about the extension's direction, join the conversation
in [GitHub Discussions](https://github.com/modelcontextprotocol/ext-apps/discussions).