# MCP Apps
Source: https://modelcontextprotocol.io/extensions/apps/overview

Interactive UI applications that render inside MCP hosts like Claude Desktop

> [!TIP]
>
> For comprehensive API documentation, advanced patterns, and the full specification, visit the [official MCP Apps documentation](https://apps.extensions.modelcontextprotocol.io).

Text responses can only go so far. Sometimes users need to interact with data, not
just read about it. MCP Apps let servers return interactive HTML interfaces (data
visualizations, forms, dashboards) that render directly in the chat.

![An Excalidraw MCP App drawing a sequence diagram inside a Claude conversation](https://mintcdn.com/mcp/jbEkS7m9mV8aY_kB/images/apps/excalidraw.gif?s=c783b088f3c687e4dd4cf05c0d20f325)

Excalidraw MCP App, running in Claude

## Why not just build a web app?

You could build a standalone web app and send users a link. However, MCP Apps
offer these key advantages that a separate page can't match:

* **Context preservation.** The app lives inside the conversation. Users don't
  switch tabs, lose their place, or wonder which chat thread had that dashboard.
  The UI is right there, alongside the discussion that led to it.
* **Bidirectional data flow.** Your app can call any tool on the MCP server, and
  the host can push fresh results to your app. A standalone web app would need its
  own API, authentication, and state management. MCP Apps get this via existing
  MCP patterns.
* **Integration with the host's capabilities**. The app can delegate actions to the host, which can then invoke the capabilities and tools the user has already connected (subject to user consent). Instead of every app implementing and maintaining direct integrations (e.g., email providers), the app can request an outcome (like "schedule this meeting"), and the host routes it through the user's existing connected capabilities.
* **Security guarantees.** MCP Apps run in a sandboxed iframe controlled by the
  host. They can't access the parent page, steal cookies, or escape their
  container. This means hosts can safely render third-party apps without trusting
  the server author completely.

If your use case doesn't benefit from these properties, a regular web app might
be simpler. But if you want tight integration with the LLM-based conversation,
MCP Apps are a much better tool.

## How MCP Apps work

Traditional MCP tools return text, images, resources or structured data that the host displays as
part of the conversation. MCP Apps extend this pattern by allowing tools to
declare a reference to an interactive UI in their tool description that the host
renders in place.

The core pattern combines two MCP primitives: a tool that declares a UI resource
in its description, plus a UI resource that renders data as an interactive HTML
interface.

When a large language model (LLM) decides to call a tool that supports MCP Apps,
here's what happens:

1. **UI preloading**: The tool description includes a `_meta.ui.resourceUri`
   field pointing to a `ui://` resource. The host can preload this resource before
   the tool is even called, enabling features like streaming tool inputs to the
   app.

2. **Resource fetch**: The host fetches the UI resource from the server. This
   resource contains an HTML page, often bundled with its JavaScript and CSS for
   simplicity. Apps can also load external scripts and resources from origins
   specified in `_meta.ui.csp`.

3. **Sandboxed rendering**: Web hosts typically render the HTML inside a
   sandboxed [iframe](https://developer.mozilla.org/en-US/docs/Web/HTML/Element/iframe)
   within the conversation. The sandbox restricts the app's access to the parent
   page, ensuring security. The resource's `_meta.ui` object can include
   `permissions` to request additional capabilities (e.g., microphone, camera)
   and `csp` to control what external origins the app can load resources from.

4. **Bidirectional communication**: The app and host communicate through a
   JSON-RPC protocol that forms its own dialect of MCP. Some requests and
   notifications are shared with the core MCP protocol (e.g., `tools/call`), some
   are similar (e.g., `ui/initialize`), and most are new with a `ui/` method name
   prefix. The app can request tool calls, send messages, update the model's
   context, and receive data from the host.

```mermaid theme={null}
sequenceDiagram
    participant User
    participant Agent
    participant App as MCP App iframe
    participant Server as MCP Server

    User->>Agent: "show me analytics"
    Note over User,App: Interactive app rendered in chat
    Agent->>Server: tools/call
    Server-->>Agent: tool input/result
    Agent-->>App: tool result pushed to app
    User->>App: user interacts
    App->>Agent: tools/call request
    Agent->>Server: tools/call (forwarded)
    Server-->>Agent: fresh data
    Agent-->>App: fresh data
    Note over User,App: App updates with new data
    App-->>Agent: context update
```

The app stays isolated from the host but can still call MCP tools through the
secure postMessage channel.

## When to use MCP Apps

MCP Apps are a good fit when your use case involves:

**Exploring complex data.** A user asks "show me sales by region." A text
response might list numbers, but an MCP App can render an interactive map where
users click regions to drill down, hover for details, and toggle between
metrics, all without additional prompts.

**Configuring with many options.** Setting up a deployment involves dozens of
interdependent choices. Rather than a back-and-forth conversation ("Which
region?" "What instance size?" "Enable autoscaling?"), an MCP App presents a
form where users see all options at once, with validation and defaults.

**Viewing rich media.** When a user asks to review a PDF, see a 3D model, or
preview generated images, text descriptions fall short. An MCP App embeds the
actual viewer (pan, zoom, rotate) directly in the conversation.

**Real-time monitoring.** A dashboard showing live metrics, logs, or system
status needs continuous updates. An MCP App maintains a persistent connection,
updating the display as data changes without requiring the user to ask "what's
the status now?"

**Multi-step workflows.** Approving expense reports, reviewing code changes, or
triaging issues involves examining items one by one. An MCP App provides
navigation controls, action buttons, and state that persists across
interactions.

## Security model

MCP Apps run in a sandboxed
[iframe](https://developer.mozilla.org/docs/Web/HTML/Element/iframe), which
provides strong isolation from the host application. The sandbox prevents your
app from accessing the parent window's
[DOM](https://developer.mozilla.org/docs/Web/API/Document_Object_Model), reading
the host's cookies or local storage, navigating the parent page, or executing
scripts in the parent context.

All communication between your app and the host goes through the
[postMessage API](https://developer.mozilla.org/docs/Web/API/Window/postMessage).
The host controls which capabilities your app can access. For example, a host
might restrict which tools an app can call or disable the `sendOpenLink` capability.

The sandbox is designed to prevent apps from escaping to access the host or user data.

## Framework support

MCP Apps use their own dialect of MCP, built on JSON-RPC like the core protocol.
Some messages are shared with regular MCP (e.g., `tools/call`), while others are
specific to apps (e.g., `ui/initialize`). The transport is
[postMessage](https://developer.mozilla.org/docs/Web/API/Window/postMessage)
instead of stdio or HTTP. Since it's all standard web primitives, you can use any
framework or none at all.

The `App` class from `@modelcontextprotocol/ext-apps` is a convenience wrapper,
not a requirement. You can implement the
[postMessage protocol](https://github.com/modelcontextprotocol/ext-apps/blob/main/specification/2026-01-26/apps.mdx)
directly if you prefer to avoid dependencies or need tighter control.

The [examples directory](https://github.com/modelcontextprotocol/ext-apps/tree/main/examples)
includes starter templates for React, Vue, Svelte, Preact, Solid, and vanilla
JavaScript. These demonstrate recommended patterns for each framework's system,
but they're examples rather than requirements. You can choose whatever works
best for your use case.

## Client support

> [!NOTE]
>
> MCP Apps is an extension to the [core MCP specification](/specification/latest). Host support varies by client.

See the [client matrix](/extensions/client-matrix) for the clients that support MCP Apps.

If you're building an MCP client and want to support MCP Apps, you have two options:

1. **Use a framework**: The [`@mcp-ui/client`](https://github.com/MCP-UI-Org/mcp-ui)
   package provides React components for rendering and interacting with MCP Apps
   views in your host application. See the
   [MCP-UI documentation](https://mcpui.dev/) for usage details.

2. **Build on AppBridge**: The SDK includes an
   [**App Bridge**](https://apps.extensions.modelcontextprotocol.io/api/modules/app-bridge.html)
   module that handles rendering apps in sandboxed iframes, message passing, tool
   call proxying, and security policy enforcement. The
   [basic-host example](https://github.com/modelcontextprotocol/ext-apps/tree/main/examples/basic-host)
   shows how to integrate it.

See the [API documentation](https://apps.extensions.modelcontextprotocol.io/api/)
for implementation details.

## Examples

The [ext-apps repository](https://github.com/modelcontextprotocol/ext-apps/tree/main/examples)
includes ready-to-run examples demonstrating different use cases:

* **3D and visualization**:
  [map-server](https://github.com/modelcontextprotocol/ext-apps/tree/main/examples/map-server)
  (CesiumJS globe),
  [threejs-server](https://github.com/modelcontextprotocol/ext-apps/tree/main/examples/threejs-server)
  (Three.js scenes),
  [shadertoy-server](https://github.com/modelcontextprotocol/ext-apps/tree/main/examples/shadertoy-server)
  (shader effects)
* **Data exploration**:
  [cohort-heatmap-server](https://github.com/modelcontextprotocol/ext-apps/tree/main/examples/cohort-heatmap-server),
  [customer-segmentation-server](https://github.com/modelcontextprotocol/ext-apps/tree/main/examples/customer-segmentation-server),
  [wiki-explorer-server](https://github.com/modelcontextprotocol/ext-apps/tree/main/examples/wiki-explorer-server)
* **Business applications**:
  [scenario-modeler-server](https://github.com/modelcontextprotocol/ext-apps/tree/main/examples/scenario-modeler-server),
  [budget-allocator-server](https://github.com/modelcontextprotocol/ext-apps/tree/main/examples/budget-allocator-server)
* **Media**:
  [pdf-server](https://github.com/modelcontextprotocol/ext-apps/tree/main/examples/pdf-server),
  [video-resource-server](https://github.com/modelcontextprotocol/ext-apps/tree/main/examples/video-resource-server),
  [sheet-music-server](https://github.com/modelcontextprotocol/ext-apps/tree/main/examples/sheet-music-server),
  [say-server](https://github.com/modelcontextprotocol/ext-apps/tree/main/examples/say-server)
  (text-to-speech)
* **Utilities**:
  [qr-server](https://github.com/modelcontextprotocol/ext-apps/tree/main/examples/qr-server),
  [system-monitor-server](https://github.com/modelcontextprotocol/ext-apps/tree/main/examples/system-monitor-server),
  [transcript-server](https://github.com/modelcontextprotocol/ext-apps/tree/main/examples/transcript-server)
  (speech-to-text)
* **Starter templates**:
  [React](https://github.com/modelcontextprotocol/ext-apps/tree/main/examples/basic-server-react),
  [Vue](https://github.com/modelcontextprotocol/ext-apps/tree/main/examples/basic-server-vue),
  [Svelte](https://github.com/modelcontextprotocol/ext-apps/tree/main/examples/basic-server-svelte),
  [Preact](https://github.com/modelcontextprotocol/ext-apps/tree/main/examples/basic-server-preact),
  [Solid](https://github.com/modelcontextprotocol/ext-apps/tree/main/examples/basic-server-solid),
  [vanilla JavaScript](https://github.com/modelcontextprotocol/ext-apps/tree/main/examples/basic-server-vanillajs)

To start building your own MCP App, see the [build guide](/extensions/apps/build).